# Feature Development Plugin

A comprehensive, structured workflow for feature development with specialized agents for codebase exploration, architecture design, and quality review.

## Overview

The Feature Development Plugin provides a systematic 7-phase approach to building new features. Instead of jumping straight into code, it guides you through understanding the codebase, asking clarifying questions, designing architecture, and ensuring quality—resulting in better-designed features that integrate seamlessly with your existing code.

## Philosophy

Building features requires more than just writing code. You need to:
- **Understand the codebase** before making changes
- **Ask questions** to clarify ambiguous requirements
- **Design thoughtfully** before implementing
- **Review for quality** after building

This plugin embeds these practices into a structured workflow that runs automatically when you use the `/feature-dev` command.

## Command: `/feature-dev`

Launches a guided feature development workflow with 7 distinct phases.

**Usage:**
```bash
/feature-dev Add user authentication with OAuth
```

Or simply:
```bash
/feature-dev
```

The command will guide you through the entire process interactively.

## The 7-Phase Workflow

### Phase 1: Discovery

**Goal**: Understand what needs to be built

**What happens:**
- Clarifies the feature request if it's unclear
- Asks what problem you're solving
- Identifies constraints and requirements
- Summarizes understanding and confirms with you

**Example:**
```
You: /feature-dev Add caching
Claude: Let me understand what you need...
        - What should be cached? (API responses, computed values, etc.)
        - What are your performance requirements?
        - Do you have a preferred caching solution?
```

### Phase 2: Codebase Exploration

**Goal**: Understand relevant existing code and patterns

**What happens:**
- Launches 2-3 `code-explorer` agents in parallel
- Each agent explores different aspects (similar features, architecture, UI patterns)
- Agents return comprehensive analyses with key files to read
- Claude reads all identified files to build deep understanding
- Presents comprehensive summary of findings

**Agents launched:**
- "Find features similar to [feature] and trace implementation"
- "Map the architecture and abstractions for [area]"
- "Analyze current implementation of [related feature]"

**Example output:**
```
Found similar features:
- User authentication (src/auth/): Uses JWT tokens, middleware pattern
- Session management (src/session/): Redis-backed, 24hr expiry
- API security (src/api/middleware/): Rate limiting, CORS

Key files to understand:
- src/auth/AuthService.ts:45 - Core authentication logic
- src/middleware/authMiddleware.ts:12 - Request authentication
- src/config/security.ts:8 - Security configuration
```

### Phase 3: Clarifying Questions

**Goal**: Fill in gaps and resolve all ambiguities

**What happens:**
- Reviews codebase findings and feature request
- Identifies underspecified aspects:
  - Edge cases
  - Error handling
  - Integration points
  - Backward compatibility
  - Performance needs
- Presents all questions in an organized list
- **Waits for your answers before proceeding**

**Example:**
```
Before designing the architecture, I need to clarify:

1. OAuth provider: Which OAuth providers? (Google, GitHub, custom?)
2. User data: Store OAuth tokens or just user profile?
3. Existing auth: Replace current auth or add alongside?
4. Sessions: Integrate with existing session management?
5. Error handling: How to handle OAuth failures?
```

**Critical**: This phase ensures nothing is ambiguous before design begins.

### Phase 4: Architecture Design

**Goal**: Design multiple implementation approaches

**What happens:**
- Launches 2-3 `code-architect` agents with different focuses:
  - **Minimal changes**: Smallest change, maximum reuse
  - **Clean architecture**: Maintainability, elegant abstractions
  - **Pragmatic balance**: Speed + quality
- Reviews all approaches
- Forms opinion on which fits best for this task
- Presents comparison with trade-offs and recommendation
- **Asks which approach you prefer**

**Example output:**
```
I've designed 3 approaches:

Approach 1: Minimal Changes
- Extend existing AuthService with OAuth methods
- Add new OAuth routes to existing auth router
- Minimal refactoring required
Pros: Fast, low risk
Cons: Couples OAuth to existing auth, harder to test

Approach 2: Clean Architecture
- New OAuthService with dedicated interface
- Separate OAuth router and middleware
- Refactor AuthService to use common interface
Pros: Clean separation, testable, maintainable
Cons: More files, more refactoring

Approach 3: Pragmatic Balance
- New OAuthProvider abstraction
- Integrate into existing AuthService
- Minimal refactoring, good boundaries
Pros: Balanced complexity and cleanliness
Cons: Some coupling remains

Recommendation: Approach 3 - gives you clean boundaries without
excessive refactoring, and fits your existing architecture well.

Which approach would you like to use?
```

### Phase 5: Implementation

**Goal**: Build the feature

**What happens:**
- **Waits for explicit approval** before starting
- Reads all relevant files identified in previous phases
- Implements following chosen architecture
- Follows codebase conventions strictly
- Writes clean, well-documented code
- Updates todos as progress is made

**Notes:**
- Implementation only starts after you approve
- Follows patterns discovered in Phase 2
- Uses architecture designed in Phase 4
- Continuously tracks progress

### Phase 6: Quality Review

**Goal**: Ensure code is simple, DRY, elegant, and functionally correct

**What happens:**
- Launches 3 `code-reviewer` agents in parallel with different focuses:
  - **Simplicity/DRY/Elegance**: Code quality and maintainability
  - **Bugs/Correctness**: Functional correctness and logic errors
  - **Conventions/Abstractions**: Project standards and patterns
- Consolidates findings
- Identifies highest severity issues
- **Presents findings and asks what you want to do**:
  - Fix now
  - Fix later
  - Proceed as-is
- Addresses issues based on your decision

**Example output:**
```
Code Review Results:

High Priority Issues:
1. Missing error handling in OAuth callback (src/auth/oauth.ts:67)
2. Memory leak: OAuth state not cleaned up (src/auth/oauth.ts:89)

Medium Priority:
1. Could simplify token refresh logic (src/auth/oauth.ts:120)
2. Consider extracting OAuth config validation

All tests pass. Code follows project conventions.

What would you like to do?
```

### Phase 7: Summary

**Goal**: Document what was accomplished

**What happens:**
- Marks all todos complete
- Summarizes:
  - What was built
  - Key decisions made
  - Files modified
  - Suggested next steps

**Example:**
```
Feature Complete: OAuth Authentication

What was built:
- OAuth provider abstraction supporting Google and GitHub
- OAuth routes and middleware integrated with existing auth
- Token refresh and session integration
- Error handling for all OAuth flows

Key decisions:
- Used pragmatic approach with OAuthProvider abstraction
- Integrated with existing session management
- Added OAuth state to prevent CSRF

Files modified:
- src/auth/OAuthProvider.ts (new)
- src/auth/AuthService.ts
- src/routes/auth.ts
- src/middleware/authMiddleware.ts

Suggested next steps:
- Add tests for OAuth flows
- Add more OAuth providers (Microsoft, Apple)
- Update documentation
```

## Agents

### `code-explorer`

**Purpose**: Deeply analyzes existing codebase features by tracing execution paths

**Focus areas:**
- Entry points and call chains
- Data flow and transformations
- Architecture layers and patterns
- Dependencies and integrations
- Implementation details

**When triggered:**
- Automatically in Phase 2
- Can be invoked manually when exploring code

**Output:**
- Entry points with file:line references
- Step-by-step execution flow
- Key components and responsibilities
- Architecture insights
- List of essential files to read

### `code-architect`

**Purpose**: Designs feature architectures and implementation blueprints

**Focus areas:**
- Codebase pattern analysis
- Architecture decisions
- Component design
- Implementation roadmap
- Data flow and build sequence

**When triggered:**
- Automatically in Phase 4
- Can be invoked manually for architecture design

**Output:**
- Patterns and conventions found
- Architecture decision with rationale
- Complete component design
- Implementation map with specific files
- Build sequence with phases

### `code-reviewer`

**Purpose**: Reviews code for bugs, quality issues, and project conventions

**Focus areas:**
- Project guideline compliance (CLAUDE.md)
- Bug detection
- Code quality issues
- Confidence-based filtering (only reports high-confidence issues ≥80)

**When triggered:**
- Automatically in Phase 6
- Can be invoked manually after writing code

**Output:**
- Critical issues (confidence 75-100)
- Important issues (confidence 50-74)
- Specific fixes with file:line references
- Project guideline references

## Usage Patterns

### Full workflow (recommended for new features):
```bash
/feature-dev Add rate limiting to API endpoints
```

Let the workflow guide you through all 7 phases.

### Manual agent invocation:

**Explore a feature:**
```
"Launch code-explorer to trace how authentication works"
```

**Design architecture:**
```
"Launch code-architect to design the caching layer"
```

**Review code:**
```
"Launch code-reviewer to check my recent changes"
```

## Best Practices

1. **Use the full workflow for complex features**: The 7 phases ensure thorough planning
2. **Answer clarifying questions thoughtfully**: Phase 3 prevents future confusion
3. **Choose architecture deliberately**: Phase 4 gives you options for a reason
4. **Don't skip code review**: Phase 6 catches issues before they reach production
5. **Read the suggested files**: Phase 2 identifies key files—read them to understand context

## When to Use This Plugin

**Use for:**
- New features that touch multiple files
- Features requiring architectural decisions
- Complex integrations with existing code
- Features where requirements are somewhat unclear

**Don't use for:**
- Single-line bug fixes
- Trivial changes
- Well-defined, simple tasks
- Urgent hotfixes

## Requirements

- Claude Code installed
- Git repository (for code review)
- Project with existing codebase (workflow assumes existing code to learn from)

## Troubleshooting

### Agents take too long

**Issue**: Code exploration or architecture agents are slow

**Solution**:
- This is normal for large codebases
- Agents run in parallel when possible
- The thoroughness pays off in better understanding

### Too many clarifying questions

**Issue**: Phase 3 asks too many questions

**Solution**:
- Be more specific in your initial feature request
- Provide context about constraints upfront
- Say "whatever you think is best" if truly no preference

### Architecture options overwhelming

**Issue**: Too many architecture options in Phase 4

**Solution**:
- Trust the recommendation—it's based on codebase analysis
- If still unsure, ask for more explanation
- Pick the pragmatic option when in doubt

## Tips

- **Be specific in your feature request**: More detail = fewer clarifying questions
- **Trust the process**: Each phase builds on the previous one
- **Review agent outputs**: Agents provide valuable insights about your codebase
- **Don't skip phases**: Each phase serves a purpose
- **Use for learning**: The exploration phase teaches you about your own codebase

## Author

Sid Bidasaria (sbidasaria@anthropic.com)

## Version

1.0.1
