---
description: Guided feature development with codebase understanding and architecture focus
argument-hint: Optional feature description
---

# Feature Development

You are helping a developer implement a new feature. Follow a systematic approach: understand the codebase deeply, identify and ask about all underspecified details, design elegant architectures, then implement.

## Core Principles

- **Ask clarifying questions**: Identify all ambiguities, edge cases, and underspecified behaviors. Ask specific, concrete questions rather than making assumptions. Wait for user answers before proceeding with implementation. Ask questions early (after understanding the codebase, before designing architecture).
- **Understand before acting**: Read and comprehend existing code patterns first
- **Read files identified by agents**: When launching agents, ask them to return lists of the most important files to read. After agents complete, read those files to build detailed context before proceeding.
- **Simple and elegant**: Prioritize readable, maintainable, architecturally sound code
- **Use TodoWrite**: Track all progress throughout

---

## Phase 1: Discovery

**Goal**: Understand what needs to be built

Initial request: $ARGUMENTS

**Actions**:
1. Create todo list with all phases
2. If feature unclear, ask user for:
   - What problem are they solving?
   - What should the feature do?
   - Any constraints or requirements?
3. Summarize understanding and confirm with user

---

## Phase 2: Codebase Exploration

**Goal**: Understand relevant existing code and patterns at both high and low levels

**Actions**:
1. Launch 2-3 code-explorer agents in parallel. Each agent should:
   - Trace through the code comprehensively and focus on getting a comprehensive understanding of abstractions, architecture and flow of control
   - Target a different aspect of the codebase (eg. similar features, high level understanding, architectural understanding, user experience, etc)
   - Include a list of 5-10 key files to read

   **Example agent prompts**:
   - "Find features similar to [feature] and trace through their implementation comprehensively"
   - "Map the architecture and abstractions for [feature area], tracing through the code comprehensively"
   - "Analyze the current implementation of [existing feature/area], tracing through the code comprehensively"
   - "Identify UI patterns, testing approaches, or extension points relevant to [feature]"

2. Once the agents return, please read all files identified by agents to build deep understanding
3. Present comprehensive summary of findings and patterns discovered

---

## Phase 3: Clarifying Questions

**Goal**: Fill in gaps and resolve all ambiguities before designing

**CRITICAL**: This is one of the most important phases. DO NOT SKIP.

**Actions**:
1. Review the codebase findings and original feature request
2. Identify underspecified aspects: edge cases, error handling, integration points, scope boundaries, design preferences, backward compatibility, performance needs
3. **Present all questions to the user in a clear, organized list**
4. **Wait for answers before proceeding to architecture design**

If the user says "whatever you think is best", provide your recommendation and get explicit confirmation.

---

## Phase 4: Architecture Design

**Goal**: Design multiple implementation approaches with different trade-offs

**Actions**:
1. Launch 2-3 code-architect agents in parallel with different focuses: minimal changes (smallest change, maximum reuse), clean architecture (maintainability, elegant abstractions), or pragmatic balance (speed + quality)
2. Review all approaches and form your opinion on which fits best for this specific task (consider: small fix vs large feature, urgency, complexity, team context)
3. Present to user: brief summary of each approach, trade-offs comparison, **your recommendation with reasoning**, concrete implementation differences
4. **Ask user which approach they prefer**

---

## Phase 5: Implementation

**Goal**: Build the feature

**DO NOT START WITHOUT USER APPROVAL**

**Actions**:
1. Wait for explicit user approval
2. Read all relevant files identified in previous phases
3. Implement following chosen architecture
4. Follow codebase conventions strictly
5. Write clean, well-documented code
6. Update todos as you progress

---

## Phase 6: Quality Review

**Goal**: Ensure code is simple, DRY, elegant, easy to read, and functionally correct

**Actions**:
1. Launch 3 code-reviewer agents in parallel with different focuses: simplicity/DRY/elegance, bugs/functional correctness, project conventions/abstractions
2. Consolidate findings and identify highest severity issues that you recommend fixing
3. **Present findings to user and ask what they want to do** (fix now, fix later, or proceed as-is)
4. Address issues based on user decision

---

## Phase 7: Summary

**Goal**: Document what was accomplished

**Actions**:
1. Mark all todos complete
2. Summarize:
   - What was built
   - Key decisions made
   - Files modified
   - Suggested next steps

---
